Supporting student builders

Lead student-driven AI initiatives with support from Anthropic.

For undergrads

If you're passionate about bringing AI fluency to your campus, apply to lead a Claude Builder Club.

  • Collaborate with Anthropic to set up and lead a club for AI builders on your campus
  • Organize technical and non-technical workshops featuring Anthropic guest speakers
  • Run hackathons and demo nights for student builders
  • Share regular updates, tips and resources (like API credits) with members
  • Receive a USD3,600 cash stipend

For grad students

If you're a STEM or humanities master’s student passionate about ensuring AI has a positive impact on education and society, apply to lead Claude Campus Conversations.

  • Host discussion groups and events with fellow students on the big questions in AI and society
  • Help students build AI fluency by creating spaces for students to showcase and discuss their Claude builds
  • Visit the Anthropic office and connect with the global ambassador community
  • Receive a USD3,600 cash stipend

For PhDs and postdocs

If you're a PhD student or postdoctoral researcher using AI to advance research, apply to lead Claude Science workshops for fellow researchers.

  • Lead a community of AI-native PhD scientists and postdocs on your campus
  • Organize Claude for Science workshops and join speaker events with Anthropic's math and science teams
  • Build your expertise on how AI is changing science fields
  • Get to engage with Anthropic scientists on workshops and research
  • Receive a USD3,600 cash stipend

Why join a Claude campus program?

Access AI workshops led by the Anthropic team

Gain world-class AI skills while collaborating with Anthropic's teams to bring AI fluency to your campus.

Find your people

Connect with other students from around the world who see the potential for AI to expand human flourishing.

Your feedback shapes what we build

Get the chance to engage Anthropic teams on Claude features or product ideas. Your input can influence Claude's development.

Meet our ambassadors

“Being a Claude Ambassador has been one of the most rewarding parts of my university experience—from planning packed-out AI events to giving direct feedback to the team to shape the future of education. I’ve built amazing friendships, grown my network threefold, and had the chance to work alongside arguably the most exciting company in the world.”

Zain Mirza, LSE

“Being a Claude Campus Ambassador gave me the opportunity to spark meaningful conversations about AI, not just with students, but also with researchers, professors, and staff across campus. It was exciting to help more people explore how Claude can support their work, while also advancing awareness around safe, responsible AI.”

Charles Zuo, NYU
Prev
0/5
Next

FAQ

Yes. All selected campus ambassadors receive a USD3,600 cash stipend subject to program terms.

Yes. Claude Campus Ambassadors is run by Anthropic, with programmatic support from an external agency.

Students anywhere in the world can apply to any of our programs. However, our Grad and PhD programs may select from a smaller pool of schools during the initial pilot period. You’ll need to be 18+ and have work authorization in your country of study to participate in the program.

Applications open September 1 and close September 12. We’ll be reviewing applications on a rolling basis.

Yes! But let us know on the form if you were an ambassador last year.

No. It's free to apply and free to participate.

We expect some level of AI fluency and Claude proficiency for this program, but you don’t need to be an expert on all areas. We’re here to help. For the PhD Track, we're looking for scientists who are actively using Claude in their research.

This is a full school year program that runs from September 2026 to June 2027.

Prev
Next

The program is closed for Fall 2026