Claude Frontier Academy

Where organizations nominate their strongest people to build deep, hands-on skills with Claude.

  • $100M

    initial investment, starting with the Frontier Deployed Engineer Residency

  • 10,000

    Frontier Deployed Engineers by the end of 2027

  • 2027

    additional programs to be announced

Talent is one of the most pressing issues in AI implementation. A small team of high-agency people with the right skills and access to Claude can transform an entire company. The hard part is building that depth of talent: engineers with the highest level of AI fluency who can take Claude from an idea to a system in production and turn it into faster processes and new products and services. The engineers who drive the most value share a way of working. They choose the problems worth solving, build on the company’s own systems and data, get the work through security review, and change how the teams around them work. Then they teach others, and the skills spread through the company. One team like that can change how a business operates, and the companies moving fastest with AI are the ones turning a few of those people into many. Claude Frontier Academy is built from our own work deploying Claude inside the world’s largest enterprises and the professional services organizations that serve them. It trains people the way our own engineers learn, to the standard of Anthropic’s own engineers, so they can lead the hardest Claude work and spread those skills across their organizations.

How the Academy works

Organizations are putting AI to work to speed up how they operate and to create new products and services. Success depends on people with the skills to make that happen. Claude Frontier Academy is built to provide deep, hands-on training in these skills.

  • Nomination only, with a high bar for every program

  • Designed by Anthropic practitioners

  • Grounded in real work

  • Small cohorts with peers from other leading organizations

  • Leads to an Anthropic credential that proves capability

  • Starts with enterprise customers and partners, and will grow to serve more roles over time

The Frontier Deployed Engineer Residency follows the medical model for building expertise. Doctors learn from practicing physicians, train on real cases, and are assessed before they practice alone. Likewise, engineers in the Residency learn from practitioners, practice on realistic cases, and are assessed on their work before they earn the credential. The goal is agentic systems that change how a business runs, from faster, redesigned processes to new products and services. The program is for hands-on software engineers with strong fundamentals, a record of building with LLMs, and experience helping others adopt AI.

The intensive · 4 days

Residents spend three days in person building a Claude system for a simulated enterprise, from the first customer request through security review to handover. On the fourth day, they’re graded on a new scenario. Those who pass earn their first badge: Claude Resident Engineer.

The residency · 12 weeks

Residents then spend 12 weeks leading a Claude deployment at their own organization, with cohort-based mentorship and support from Anthropic engineers.

The credential · assessment

After the 12-week residency, residents are assessed on a final practical to earn the final badge: Claude Frontier Deployed Engineer. Anthropic expects to award the first in early 2027.

Interested in the FDE Residency?

The FDE Residency is in early access with a select group of customers and partners. We expect to expand the program to meet demand. In the meantime, you can register your interest with your Anthropic account team, or, if you’re a partner, with your partner manager.

Claude Frontier Academy | Claude by Anthropic