Claude Startups
Start up and stand out
Build your company on Claude. Explore the products startups build with, see how founders are shipping, and get stories and playbooks in your inbox. Subscribe to the Claude Startup newsletter to stay connected.
Claude products for startups give you everything you need to build your idea and support your team.
Claude API
Build on frontier intelligence by adding Claude models with a single integration.
Claude Code
Ship faster with Claude Code. Describe what you need and Claude Code works across your code to build, debug, and ship it.
Claude Managed Agents
Create your own production agents with MCP, code execution, and tool use. Go from prototype to deployed agents in days.
Customer stories
A look inside the startups and founders using Claude. See what they shipped and how Claude transformed their business.
Stories, playbooks, and lessons from founders shipping with Claude.
The conversation covers multi-agent orchestration, MCP in production, autonomous agent design, and the tradeoffs each team has worked through along the way.
Claude Startups is our program for early-stage founders. Members get access to offers, tools, and events to help run their business using Claude. Our current cohort is now full, and we’re not accepting new applications right now.
Tools to run an AI-native company
Access discounts and credits worth up to $45,000 from companies building with Claude.
A support system as you grow
Members can join live group sessions with Anthropic’s Applied AI team and exclusive Claude Startup events, hackathons, and community meetups.
Meet in person, online, and everywhere builders gather.
Claude Founder House San Francisco
October 6–8, 2026
Join the Anthropic team at the Claude Founder House during SF Tech Week, built for the next generation of great AI companies. Come cowork with our team, join us for a number of talks and workshops, and close the week out with our Founder Salon.
From Anthropic
Founder House, Founder Days, Builder Days, and hackathons hosted by our team.
From the community
Meetups and demo nights organized by founders building with Claude.
From anywhere
Livestreams, AMAs, and on-demand sessions you can watch on your own time.
Claude Startups is Anthropic’s program for early-stage founders building on Claude. Members get access to offers, tools, and events to help run their business using Claude. Interest in the program has been far higher than we expected, and our current cohort is now full, so we’re not accepting new applications right now. Subscribe to the Claude Startup newsletter to hear when applications open for the next cohort and get the latest updates for startups building on Claude.
Yes, the program is continuing for current members. Your membership includes offers on AI-native tools through the Claude Startup Stack, access to group sessions with Anthropic’s Applied AI team every other week, and invites to Claude Startup events, hackathons, and community meetups.
Our current cohort is now full, so we weren’t able to move forward with applications that were still in review, and we’ve emailed everyone affected. While we didn’t have space for more members this cohort, we encourage you to apply when applications open for the next one.
Offers from AI-native companies building on Claude, across sales, design, data, meetings, and engineering. Members redeem each offer with a code in the Claude Console.
Applied AI sessions are live group sessions for members, held every other week in a webinar format. Each one covers a topic and includes an AMA with Anthropic’s Applied AI team. Members get a link to register by email and in the Claude Startups portal.
No. Claude Startups credits apply to the first-party Claude API through Claude Console. They can’t be used on AWS, Google Cloud, Azure, or other third-party platforms.
You may be eligible to receive up to $100K in additional API credits, claimed through your VC.
Subscribe to the Claude Startup newsletter for founder stories, playbooks, and product news.
Build with us
Get founder stories, playbooks, and product news for startups building on Claude.


