Claude Team plan for scientists
Putting Claude in the hands of scientists
Scientists at academic and nonprofit research institutions around the world can now get Claude at a discounted rate to start.
Limited availability, final pricing confirmed after verification at sign up; terms apply (opens in new tab).
A workbench built for science
Claude generates and tests hypotheses, writes code, and runs analyses on your data. It scales compute from your laptop to hundreds of GPUs on demand, and traces steps from data wrangling to publication.
Grounded in scientific research
Claude cites its sources, shows the math behind results, and pushes back when the evidence doesn’t support the claim.
One plan that grows with you
Start free, bring your group into one shared workspace, and scale up as your projects demand it. Your research data stays yours.
Fusion of astronomical datasets
Create a map of the full sky in ultraviolet by combining and calibrating observations from different space telescopes. Use statistical techniques to fill in regions with missing data.
Analyze biological data end to end
Analyze molecular datasets like scRNA, WGS, ATAC, MS-Spec, and more from raw feature counts to biologically resolved results. Claude scales your analysis and fits quantitative models on demand.
Plan a synthesis route for any target
Run retrosynthesis on a drawn structure or SMILES, review each route for protecting-group strategy, selectivity, and step order, and land on a path from in-stock materials.
Optimize and verify quantum circuits
Claude rewrites fault tolerant quantum circuits and verifies changes, so work that used to take specialists months per circuit can run largely on its own.
Test hypotheses computationally
Run numerical experiments, compare results against theoretical predictions, and generate publication-ready figures in a fraction of the time it used to take.
Materials discovery and prediction
Work backward from target properties to candidate structures, validate them with first-principles simulations, and screen for what can be synthesized.







Claude connects to your tools
Work across your literature databases, research platforms, and productivity tools in one place.
Claude Science
Claude Science is your workbench for rigorous scientific research. It runs analyses, searches databases, and traces steps from data wrangling to publication, so you can spend more time on science.
AI for Science
Anthropic’s grant program for ambitious research funds months of sustained work through extra usage credits. We’ve backed hundreds of projects so far across institutions and scientific domains.
10,000 scientists around the world can now get Claude at no cost to start. Verified principal investigators qualify for a Claude Team subscription plan and then add their research team to Standard Seats for free, or Premium seats for $15 per month.
Promotional pricing for 12 months for verified research groups.
Limited availability, final pricing confirmed after verification at sign up; terms apply.
Standard
$0/month
regularly $20/month
- Access to Claude Science, Code, & Cowork
- Plugins for scientific databases and skills
- Shared projects and file creation
- Central billing and administration
- Single sign-on (SSO)
- Minimum 1 seat
Premium
$15/month
regularly $100/month
Everything in Standard, plus:
- 5x more usage*
- Higher limits for long-running analyses
Extra usage
Apply for credits
When a project outgrows existing capacity, apply for extra usage credits through the AI for Science program.
*Extra usage limits apply. Prices shown don’t include applicable tax and may change at Anthropic’s discretion.
Promotional pricing is not guaranteed, given limited availability. Final pricing confirmed after verification at sign up.
1–25 seats per group; contact us for larger groups. Annual billing available ($0 / $180 per seat).
Promotional pricing applies for 12 months from sign-up, and to charges after that date.
Read the full terms (opens in new tab)
“After collaborating with Claude Code for the past 3 months, turning one idea after another into research projects, I am totally hooked. I cannot imagine research anymore without it! Claude’s coding and reasoning capabilities are out of this world, and it’s dramatically expanded my conception of what’s possible.”
“[Claude] was extraordinarily useful for my research -- both a larger, purely empirical project with a complicated codebase, and some more basic research projects and idea seeds where I needed to prototype something quickly. It definitely changed the game for me, and I re-subscribed!”
“Claude has changed the way that I do science, from the way that I explore the literature and brainstorm for a new hypothesis, to our ability to analyze large-scale datasets and integrate diverse information sources at a scale that would be difficult to achieve otherwise. It has accelerated my work, but has also allowed me to generate testable and verifiable ideas and to think about the science in fundamentally new ways. Claude passes the scientific “deletion test” - it has become an essential tool for our work.”
“Claude has become a useful tool for our medicinal chemistry work. It pulls structure-activity trends out of dense SAR tables and can read chemistry from images into SMILES and reaction steps. We’ve even built a med chem agent using Claude that reasons over structures, computed and predicted properties, and experimental data to flag liabilities and surface which series are worth advancing.”
“Claude has helped our lab identify promising research directions to hone in on by enabling rapid preliminary analysis and statistical power prediction for complex, highly specialized experimental designs.”
“We have taken data harmonization projects and standards development efforts that would have taken a decade to complete and realized them in months. Claude has fundamentally changed how we interact with domain experts and the content we can deliver, such as for rare disease diagnostics and drug repurposing.”
“Over the last six months, Claude has become a crucial collaborator for our lab, from designing computer processors, to programming languages, to operating systems. As a team of computer systems builders, we can engage in high-risk, engineering-heavy prototyping which would be difficult to justify in the past.”
“I use Opus as an intellectual partner to find holes in my ideas before I commit resources to experiments. At the bench, I generate protocols and troubleshoot logistics in real time. With Claude Code, I automate data transformations and build analysis pipelines. As an MD-PhD student juggling course work, lab experiments, analysis, collaborations and scientific writing, having a tool this versatile has been transformative.”
“I’ve been able to take advantage of Claude’s broad knowledge to connect a research problem in theoretical particle physics to techniques developed for industrial systems engineering and number theory. Claude Code has allowed me to identify and integrate well developed libraries into our niche problem setting and explore bespoke solutions that leverage advanced reasoning capabilities. It has dramatically changed the pace and ambition of this research project.”
“‘I figured out how to do [insert X] with Claude’ has become a frequent refrain in discussions with my team. Claude is enabling my academic research group to acquire new skills and accomplish analysis tasks far more quickly.”
Principal investigators (PIs) or equivalent at accredited universities and nonprofit research institutes working in the natural sciences, mathematics, computer science, engineering, and related fields are eligible to apply.
Note: Our promotional pricing has reached capacity for labs in the following fields: Computer Science, AI/ML, Data Science and Informatics, and Software, Computer and Electrical Engineering. We encourage you to check back soon as we continue to make updates to this program.
If you are a for-profit company, contract research organization, or industry R&D team, please see our Team and Enterprise plans.
The plan includes everything in Claude Team: shared projects, Claude Science, Code, Cowork, file creation, built-in plugins for research databases, single sign-on, and central billing and administration with a minimum purchase of 1 seat.
If you’re at a for-profit organization or don’t meet the eligibility criteria, Claude Team and Claude Enterprise offer the same capabilities at standard pricing. Visit claude.com/pricing to compare plans, or contact our sales team for help choosing the right fit.
You’ll confirm your institutional affiliation and tell us briefly about your research. Most applications are reviewed within 5-7 business days. You’ll get an email when you’re approved and can add seats right away.
Standard seats are free. Premium seats are $15 per month. This is promotional pricing for verified research groups, available for 12 months from when you sign up and offered to a limited number of groups. After 12 months, seats renew at the then-current price for this plan. We will notify admins before that happens.
This promotional pricing has limited availability and is not guaranteed. Final pricing is confirmed after verification at sign up.
AI for Science is Anthropic’s grant program for ambitious research projects that need more credits than a seat provides. Groups on this plan can apply for extra usage or API credits to support months of sustained work. It’s application-based and reviewed on merit.
If a group has no activity for 90 days, we may return it to standard Team pricing so the promotional seats go to active researchers. We’ll email the admin before that happens.
No. Claude does not train on your conversations, uploaded files, or research data. Your unpublished findings, grant drafts, and proprietary datasets stay private. Admins can configure data retention policies for their team.